# Extension Support Matrix
Source: https://modelcontextprotocol.io/extensions/client-matrix

Which MCP clients implement which official extensions

This matrix shows which MCP clients support each [official extension](/extensions/overview). Extensions are always opt-in: a client only uses an extension if both client and server declare support in the `extensions` field of their [capabilities](/extensions/overview#negotiation).

> [!NOTE]
>
> This list is maintained by the community. If you notice any inaccuracies or would like to add or update information, please [submit a pull request](https://github.com/modelcontextprotocol/modelcontextprotocol/pulls).

## Extension overview

| Extension | Identifier | Description |
| - | - | - |
| [MCP Apps](/extensions/apps/overview) | `io.modelcontextprotocol/ui` | Interactive HTML interfaces rendered inline in the conversation |
| [OAuth Client Credentials](/extensions/auth/oauth-client-credentials) | `io.modelcontextprotocol/oauth-client-credentials` | Machine-to-machine auth without interactive user login |
| [Enterprise-Managed Authorization](/extensions/auth/enterprise-managed-authorization) | `io.modelcontextprotocol/enterprise-managed-authorization` | Centralized access control via enterprise IdP |
| [Skills over MCP](/extensions/skills/overview) | `io.modelcontextprotocol/skills` | Discover skills and read their instructions and supporting files |
| [Tasks](/extensions/tasks/overview) | `io.modelcontextprotocol/tasks` | Asynchronous task execution for long-running operations |
| [Events](/extensions/events/overview) | `io.modelcontextprotocol/events` | Subscribe to upstream events and receive them by poll, push or webhook |

## Support matrix

### Host applications

Apps where people use MCP servers directly, such as chat assistants, IDEs and coding agents.

| Client | [MCP Apps](/extensions/apps/overview) | [Client Credentials](/extensions/auth/oauth-client-credentials) | [Enterprise Auth](/extensions/auth/enterprise-managed-authorization) | [Skills](/extensions/skills/overview) | [Tasks](/extensions/tasks/overview) | [Events](/extensions/events/overview) |
| - | :-: | :-: | :-: | :-: | :-: | :-: |
| [Claude (web)](https://claude.ai) | | | | | | |
| [Claude Desktop](https://claude.ai/download) | | | | | | |
| [Claude Code](https://claude.com/claude-code) | | | | | | [Poll, push](https://code.claude.com/docs/en/mcp#mcp-events) |
| [VS Code GitHub Copilot](https://code.visualstudio.com/) | | | | | | |
| [Microsoft 365 Copilot](https://www.microsoft.com/microsoft-365-copilot) | | | | | | |
| [Goose](https://block.github.io/goose/) | | | | | | |
| [ChatGPT](https://chatgpt.com/) | | | | [Partial](https://developers.openai.com/plugins/build/mcp-server#import-skills-from-the-mcp-server) | | [Webhook](https://developers.openai.com/plugins/build/mcp-events) |
| [Cursor](https://cursor.com/) | | | | | | |
| [Kiro](https://kiro.dev/) | [Partial](https://github.com/kirodotdev/KiroCrew/blob/main/src/kiro_crew/docs/mcp-apps.md) | | | | | |
| [Glean](https://www.glean.com/) | | | | | | |
| [OpenCode](https://opencode.ai/) | | | | | | [Push](https://github.com/anomalyco/opencode/pull/65271) |
| [Hermes Agent](https://github.com/NousResearch/hermes-agent) | | | | | | [Webhook](https://hermes-agent.nousresearch.com/docs/user-guide/features/mcp) |
| [OpenClaw](https://github.com/openclaw/openclaw) | | | | | | [Webhook](https://docs.openclaw.ai/automation/mcp-events) |
| [Paperclip](https://paperclip.ing) | | | | | | |
| [Cherry Studio](https://cherryai.com) | [Partial](https://github.com/CherryHQ/cherry-studio/releases/tag/v2.2.5) | | | [Partial](https://github.com/CherryHQ/cherry-studio/pull/22382) | | |
| [Docker Agent](https://github.com/docker/docker-agent) | | | | | | [Push](https://github.com/docker/docker-agent/blob/main/docs/configuration/tools/index.md#experimental-mcp-events) |

### Developer tools

Tools for building, testing and debugging MCP servers.

| Client | [MCP Apps](/extensions/apps/overview) | [Client Credentials](/extensions/auth/oauth-client-credentials) | [Enterprise Auth](/extensions/auth/enterprise-managed-authorization) | [Skills](/extensions/skills/overview) | [Tasks](/extensions/tasks/overview) | [Events](/extensions/events/overview) |
| - | :-: | :-: | :-: | :-: | :-: | :-: |
| [Postman](https://postman.com) | | | | | | |
| [MCPJam](https://www.mcpjam.com/) | | | | | | |
| [MCP Inspector](https://github.com/modelcontextprotocol/inspector) | | | | | | |
| [mcpc MCP CLI](https://github.com/apify/mcpc) | | | | | | |

### Frameworks and SDKs

Libraries for building your own MCP client or agent.

| Client | [MCP Apps](/extensions/apps/overview) | [Client Credentials](/extensions/auth/oauth-client-credentials) | [Enterprise Auth](/extensions/auth/enterprise-managed-authorization) | [Skills](/extensions/skills/overview) | [Tasks](/extensions/tasks/overview) | [Events](/extensions/events/overview) |
| - | :-: | :-: | :-: | :-: | :-: | :-: |
| [MCP TypeScript SDK](https://github.com/modelcontextprotocol/typescript-sdk) | [Via ext-apps](https://github.com/modelcontextprotocol/ext-apps/blob/v2.2.0/src/app-bridge.ts) | | | | | |
| [MCP Python SDK](https://github.com/modelcontextprotocol/python-sdk) | | | | | | |
| [MCP C# SDK](https://github.com/modelcontextprotocol/csharp-sdk) | | | | | | |
| [MCP Go SDK](https://github.com/modelcontextprotocol/go-sdk) | | [Partial](https://github.com/modelcontextprotocol/go-sdk/blob/v1.9.1/auth/extauth/client_credentials.go) | | | | |
| [MCP Rust SDK](https://github.com/modelcontextprotocol/rust-sdk) | | | | | | |
| [MCP Ruby SDK](https://github.com/modelcontextprotocol/ruby-sdk) | | | | | | |
| [MCP Swift SDK](https://github.com/modelcontextprotocol/swift-sdk) | [Partial](https://github.com/modelcontextprotocol/swift-sdk/blob/1.0.0/design/apps.md) | | | | | |
| [MCP Java SDK](https://github.com/modelcontextprotocol/java-sdk) | | | | | | |
| [MCP PHP SDK](https://github.com/modelcontextprotocol/php-sdk) | | | | | | |
| [MCP Kotlin SDK](https://github.com/modelcontextprotocol/kotlin-sdk) | | | | | | |
| [fast-agent](https://github.com/evalstate/fast-agent) | | | | | | [Poll, push](https://github.com/evalstate/fast-agent/blob/main/docs/docs/mcp/events.md) |
| [mcp-use](https://github.com/mcp-use/mcp-use) | | | | | | [Poll, webhook](https://github.com/mcp-use/mcp-use/pull/3211) |
| [Eve](https://github.com/vercel/eve) | | | | | | [Webhook](https://github.com/vercel/eve/blob/main/docs/connections/mcp.mdx) |
| [Mastra](https://mastra.ai/) | | | | | | |
| [FastMCP](https://gofastmcp.com/) | | | | | | |
| [Microsoft Agent Framework](https://github.com/microsoft/agent-framework) | | | | [Partial](https://github.com/microsoft/agent-framework/pull/10275) | [Partial](https://github.com/microsoft/agent-framework/tree/main/dotnet/samples/02-agents/ModelContextProtocol/Agent_MCP_LongRunningTask_Client) | |
| [Strands Agents](https://github.com/strands-agents/harness-sdk) | | [Partial](https://github.com/strands-agents/harness-sdk/blob/main/strands-py/src/strands/tools/mcp/mcp_types.py) | | | | |

### Platforms and gateways

Platforms that manage or route connections between MCP clients and servers.

| Client | [MCP Apps](/extensions/apps/overview) | [Client Credentials](/extensions/auth/oauth-client-credentials) | [Enterprise Auth](/extensions/auth/enterprise-managed-authorization) | [Skills](/extensions/skills/overview) | [Tasks](/extensions/tasks/overview) | [Events](/extensions/events/overview) |
| - | :-: | :-: | :-: | :-: | :-: | :-: |
| [Archestra.AI](https://www.archestra.ai/) | | | | | | |
| [agentgateway](https://agentgateway.dev/) | | | | | | |
| [ToolHive](https://github.com/stacklok/toolhive) | | | | | | |
| [Kody](https://kody.codes) | | | | | | Poll, webhook |

> [!NOTE]
>
> An Events entry that names delivery modes means the client supports only those modes out of poll, push and webhook. Clients marked with a check support all three. Most of these implementations predate SEP-3415 reaching Final and track the draft specification.

> [!NOTE]
>
> Auth extension support (OAuth Client Credentials and Enterprise-Managed Authorization) is tracked separately from the core MCP authorization features. Check each extension's specification and the [ext-auth repository](https://github.com/modelcontextprotocol/ext-auth) for the latest implementation status.

## Adding extension support to your client

If you're building an MCP client and want to implement extension support:

1. Review the extension specification (e.g., in the [ext-auth](https://github.com/modelcontextprotocol/ext-auth) or [ext-apps](https://github.com/modelcontextprotocol/ext-apps) repository)
2. Declare support in the `extensions` field of the `io.modelcontextprotocol/clientCapabilities` your client sends in each request's `_meta`, and read the server's `extensions` from its [`server/discover`](/specification/draft/server/discover) response
3. Implement the extension's protocol requirements
4. Submit a pull request to update this matrix

See [Extensions Overview](/extensions/overview#negotiation) for details on the capability negotiation mechanism.