# Extensions Overview
Source: https://modelcontextprotocol.io/extensions/overview

Optional extensions to the Model Context Protocol

# MCP Extensions

MCP extensions are optional additions to the specification that define capabilities beyond the core protocol. Extensions enable functionality that may be modular (e.g., distinct features like authentication), specialized (e.g., industry-specific logic), or experimental (e.g., features being incubated for potential core inclusion).

Extensions are identified using a unique *extension identifier* with the format: `{vendor-prefix}/{extension-name}`, e.g. `io.modelcontextprotocol/oauth-client-credentials`. Identifiers follow the same rules as [`_meta` keys](/specification/draft/basic/index#_meta), with a mandatory prefix. Official extensions use the `io.modelcontextprotocol` vendor prefix.

> [!TIP]
>
> If you're building a third-party extension, use a reversed domain name you own as the vendor prefix to avoid collisions (similar to Java package naming). For example, a company owning `example.com` would use `com.example/` as their prefix (e.g., `com.example/my-extension`).

## Extension Lifecycle

Every extension is at one of three stages, and may later be promoted into the core specification. The stage decides which changes are allowed, who approves them, and what implementers can expect. For full details, see [SEP-3392: Extension Lifecycle](/seps/3392-extension-lifecycle).

| Stage | Protocol changes | Changes approved by | Entry | What implementers can expect |
| - | - | - | - | - |
| **Experimental** | Any change, at any time, without notice | Extension Maintainer | An Extension Maintainer adds it, or any Maintainer creates an `experimental-ext-` repository | Nothing. The design may change or disappear. |
| **Beta** | Any change, with breaking changes expected to be rare | Extension Maintainer | Extensions Track SEP | Real usage is welcome. Breaking changes are documented. |
| **Stable** | Only with a new core protocol revision | Extension Maintainer | Second Extensions Track SEP | Behavior is fixed within a protocol revision. |

An extension starts as Experimental and must pass through Beta, unless the Core Maintainers waive that requirement by a recorded vote. From Beta it either becomes Stable, or a Standards Track SEP promotes it into the core specification. A Stable extension can also be promoted later. Each Beta extension states its intended destination, Stable or Core, which may change while it is in Beta.

An extension's identifier does not change when its stage changes.

## Official Extension Repositories

Official extensions live inside the [Model Context Protocol GitHub organization](https://github.com/modelcontextprotocol/) in repositories with the `ext-` prefix. One repository can hold several related extensions at different stages. Inside the repository, the directory that holds an extension's specification shows its stage: `specification/experimental/`, `specification/beta/` or `specification/stable/`. Extensions that were promoted to the core specification or have ended move to `specification/archived/`.

Repositories that predate the lifecycle are still moving to this layout, so the tables below are the reference for each extension's current stage.

### MCP Authorization Extensions

> [card] [modelcontextprotocol/ext-auth](https://github.com/modelcontextprotocol/ext-auth)
>
> Extensions for supplementary authorization mechanisms beyond the core
> specification.

| Extension | Stage | Description |
| - | - | - |
| [OAuth Client Credentials](/extensions/auth/oauth-client-credentials) | Stable | OAuth 2.0 client credentials flow for machine-to-machine authentication. |
| [Enterprise-Managed Authorization](/extensions/auth/enterprise-managed-authorization) | Stable | Framework for enterprise environments requiring centralized access control. |

### MCP Apps

> [card] [modelcontextprotocol/ext-apps](https://github.com/modelcontextprotocol/ext-apps)
>
> Extensions for interactive UI elements in conversational MCP clients.

| Extension | Stage | Description |
| - | - | - |
| [MCP Apps](/extensions/apps/overview) | Stable | Allows MCP Servers to display interactive UI elements (charts, forms, video players) inline within conversations. |

To get started building MCP Apps, see the [quickstart guide](/extensions/apps/build#getting-started) or read the full [MCP Apps documentation](https://apps.extensions.modelcontextprotocol.io/api/documents/Quickstart.html).

### MCP Tasks

> [card] [modelcontextprotocol/ext-tasks](https://github.com/modelcontextprotocol/ext-tasks)
>
> Extensions for long-running operations.

| Extension | Stage | Description |
| - | - | - |
| [MCP Tasks](/extensions/tasks/overview) | Beta, to Core | Asynchronous task execution for long-running operations, with polling, mid-flight input, and durable handles. |

### Skills over MCP

> [card] [modelcontextprotocol/ext-skills](https://github.com/modelcontextprotocol/ext-skills)
>
> Discover and read Agent Skills from MCP servers.

| Extension | Stage | Description |
| - | - | - |
| [Skills over MCP](/extensions/skills/overview) | Beta, destination not yet stated | Discover workflow instructions and read supporting files through MCP resources. |

See the [Skills overview](/extensions/skills/overview) to get started and the
[client matrix](/extensions/client-matrix) for implementation support.

### MCP Server Cards

> [card] [modelcontextprotocol/ext-server-card](https://github.com/modelcontextprotocol/ext-server-card)
>
> HTTP discovery of MCP server metadata.

| Extension | Stage | Description |
| - | - | - |
| [Server Cards](/seps/2127-mcp-server-cards) | Beta, destination not yet stated | Lets clients discover a server's metadata before connecting to it. |

### MCP Events

> [card] [modelcontextprotocol/ext-events](https://github.com/modelcontextprotocol/ext-events)
>
> Subscriptions to events in upstream systems.

| Extension | Stage | Description |
| - | - | - |
| [Events](/extensions/events/overview) | Beta, destination not yet stated | Subscribe to upstream events and receive them by polling, push or webhook. |

## Experimental Extensions

Experimental extensions provide an incubation pathway for [Working Groups and Interest Groups](/community/working-interest-groups) to prototype ideas and collaborate on extension concepts before or alongside a SEP.

An Experimental extension lives either under `specification/experimental/` in an existing `ext-` repository, or in its own repository with the `experimental-ext-` prefix (e.g., `experimental-ext-interceptors`). Everything in an `experimental-ext-` repository is Experimental.

The following repositories hold Experimental work:

| Repository | Description |
| - | - |
| [experimental-ext-interceptors](https://github.com/modelcontextprotocol/experimental-ext-interceptors) | Intercepting, validating, and transforming operations such as tool calls and resource reads. |
| [experimental-ext-variants](https://github.com/modelcontextprotocol/experimental-ext-variants) | Lets a server expose several variants of itself for a client to choose from. |
| [experimental-ext-tool-annotations](https://github.com/modelcontextprotocol/experimental-ext-tool-annotations) | Draft tool annotations for action metadata and trust. |
| [experimental-ext-file-uploads](https://github.com/modelcontextprotocol/experimental-ext-file-uploads) | Moving files between a client and a tool out of band. |
| [experimental-ext-filesystems](https://github.com/modelcontextprotocol/experimental-ext-filesystems) | Operations on Resources beyond a single read, such as listing, search, and writes. |

### Ground Rules

* Every experimental extension needs to be associated with a Working Group or Interest Group
* An `experimental-ext-` repository needs to clearly indicate its experimental status (e.g., in the README), and published packages need names that indicate it too
* Implementers should pin to a tag or commit, because two revisions of an Experimental extension need not be compatible
* [Core Maintainers](/community/contributor-ladder#core-maintainer) retain oversight of experimental extensions, including the ability to archive or remove them

## Creating Extensions

1. **Prototype**: Add the extension under `specification/experimental/` in an `ext-` repository, or create an `experimental-ext-` repository.
2. **Propose Beta**: Create a SEP in the main MCP repository using the [standard SEP guidelines](/community/sep-guidelines) with type **Extensions Track**. State whether the extension is intended to become Stable or to be promoted to Core.
3. **Implement**: Build at least one reference implementation in an official SDK. This is required before the SEP can be reviewed.
4. **Review**: [Core Maintainers](/community/contributor-ladder#core-maintainer) review the SEP and have final authority over inclusion.
5. **Publish**: Once the SEP is accepted, open a PR that moves the extension to `specification/beta/` in an `ext-` repository. A Core Maintainer approves the move.
6. **Gather evidence**: During Beta, keep a public list of known implementations and the feedback received from them.
7. **Stabilize or promote**: A second Extensions Track SEP moves the extension to Stable. It needs two independent, interoperating implementations (one client-side, one server-side) and a [conformance scenario](/community/sep-guidelines#conformance-test-requirement). Alternatively, a Standards Track SEP promotes the extension into the core specification.

### Requirements

* Extension specifications need to use RFC 2119 language (MUST, SHOULD, MAY)
* Extensions must have an associated working group or interest group, and at least one Extension Maintainer listed in the repository's `MAINTAINERS.md`

### SDK Implementation

SDKs can choose to implement extensions, but it's not required for protocol conformance. SDK maintainers have full autonomy over which extensions they support. Where an SDK does support extensions, SDK documentation should list which extensions are supported.

> [!NOTE]
>
> Extensions are always disabled by default and require explicit opt-in from the developer, at every stage.

### Evolution

Changes to an extension are approved by its Extension Maintainers and don't require Core Maintainer review. The one exception is a stage change, which a Core Maintainer approves. What may change depends on the stage:

* **Experimental**: anything, at any time.
* **Beta**: prefer additive changes, such as new optional fields or capability flags in the settings object. Breaking changes are allowed but should be rare and batched, announced in the Working Group or Interest Group first, and recorded in a changelog.
* **Stable**: published as revisions keyed to core protocol revisions, such as `specification/stable/<name>/2026-07-28/`. A published revision is immutable. Changes accumulate in a `draft/` directory and take effect only with a new core protocol revision. The behavior of the extension for a pair of peers is the behavior defined for the protocol revision they negotiate.

Breaking changes keep the extension's identifier. A new identifier (e.g., `io.modelcontextprotocol/my-extension-v2`) is used only when old and new behavior must coexist under one protocol revision.

An Experimental or Beta extension that makes a breaking change should add or increment a `revision` string in its settings object, so that peers can detect a mismatch. An absent `revision` means the initial revision, and a peer that receives a `revision` it does not know should not enable the extension.

A **breaking change** is any modification that would cause existing implementations to fail or behave incorrectly, including:

* Removing or renaming fields
* Changing field types
* Altering the semantics of existing behavior
* Adding new required fields

### Promotion to Core

When a Standards Track SEP promotes an extension into the core specification in protocol revision R, the feature is core behavior for requests that declare R or later, whether or not the extension is advertised. For earlier revisions, the extension's final revision still applies, so a client that supports earlier revisions should keep advertising the extension. The extension's specification moves to `specification/archived/` once R is released.

## Negotiation

Clients and servers advertise their support for extensions in the `extensions` field within their respective capability declarations.

The examples below use protocol version `2026-07-28` and later. For `2025-11-25` and earlier, see [Initialization-Based Versions](#initialization-based-versions).

### Client Capabilities

Clients advertise extension support in `_meta["io.modelcontextprotocol/clientCapabilities"]` within each request:

```json theme={null}
{
  "jsonrpc": "2.0",
  "id": 1,
  "method": "tools/call",
  "params": {
    "name": "get_weather",
    "arguments": {
      "location": "New York"
    },
    "_meta": {
      "io.modelcontextprotocol/protocolVersion": "2026-07-28",
      "io.modelcontextprotocol/clientCapabilities": {
        "extensions": {
          "io.modelcontextprotocol/ui": {
            "mimeTypes": ["text/html;profile=mcp-app"]
          }
        }
      },
      "io.modelcontextprotocol/clientInfo": {
        "name": "ExampleClient",
        "version": "1.0.0"
      }
    }
  }
}
```

### Server Capabilities

Servers advertise extension support in the `server/discover` response:

```json theme={null}
{
  "jsonrpc": "2.0",
  "id": 1,
  "result": {
    "resultType": "complete",
    "supportedVersions": ["2026-07-28"],
    "capabilities": {
      "tools": {},
      "extensions": {
        "io.modelcontextprotocol/ui": {}
      }
    },
    "_meta": {
      "io.modelcontextprotocol/serverInfo": {
        "name": "ExampleServer",
        "version": "1.0.0"
      }
    },
    "ttlMs": 3600000,
    "cacheScope": "public"
  }
}
```

Each extension specifies the schema of its settings object; an empty object indicates no settings.

### Initialization-Based Versions

Extensions became an official part of the protocol in version `2026-07-28`. Before that, many SDKs, clients, and servers already negotiated extensions on `2025-11-25` and earlier during the [`initialize` handshake](/specification/2025-11-25/basic/lifecycle#initialization), using `params.capabilities.extensions` in the request and `result.capabilities.extensions` in the response. The extension identifiers and settings objects follow the same rules as above.

> [!NOTE]
>
> The `extensions` field is not part of the published schemas for these protocol versions, and supporting it is not required for conformance. SDKs that can carry `capabilities.extensions` through `initialize` are encouraged to do so, so that extensions work consistently across protocol versions. Check that your SDK can send and receive this field, and that the extension supports the negotiated protocol version. If the other side's capabilities omit `extensions`, or omit a given extension, treat that extension as unsupported and follow [Graceful Degradation](#graceful-degradation).

**Client request**

Clients advertise extension support in the `initialize` request:

```json theme={null}
{
  "jsonrpc": "2.0",
  "id": 1,
  "method": "initialize",
  "params": {
    "protocolVersion": "2025-11-25",
    "capabilities": {
      "elicitation": {},
      "extensions": {
        "io.modelcontextprotocol/ui": {
          "mimeTypes": ["text/html;profile=mcp-app"]
        }
      }
    },
    "clientInfo": {
      "name": "ExampleClient",
      "version": "1.0.0"
    }
  }
}
```

**Server response**

Servers advertise extension support in the `initialize` response:

```json theme={null}
{
  "jsonrpc": "2.0",
  "id": 1,
  "result": {
    "protocolVersion": "2025-11-25",
    "capabilities": {
      "tools": {},
      "extensions": {
        "io.modelcontextprotocol/ui": {}
      }
    },
    "serverInfo": {
      "name": "ExampleServer",
      "version": "1.0.0"
    }
  }
}
```

### Graceful Degradation

If one side supports an extension but the other doesn't, the supporting side needs to either fall back to core protocol behavior or reject the request with an appropriate error if the extension is mandatory.

It's a good practice to document expected fallback behavior in your extension. For example, a server offering UI-enhanced tools should still return meaningful text content for clients that don't support the UI extension. On the other hand, a server that requires a specific authentication extension can reject connections from clients that don't support it.